# Workflows

End-to-end personal Claude Code setups: how one person or one workflow combines `CLAUDE.md`, settings, hooks, skills, subagents and habits to get real work done. One folder per person or workflow, for example `workflows/<name>/`.

Each entry follows [`_template/README.md`](../../_template/README.md) and should be runnable or at least reproducible from the folder alone.
